# Answer data questions
Source: https://claude.com/docs/claude-tag/users/use-cases/answer-data-questions

Claude Tag answers data questions in the Slack thread. See warehouse queries with charts, scheduled metric reports, and charts built from channel history alone.

## How data-question prompts work

This page is for teams who answer questions from a data warehouse (the database where your analytics tables live, like BigQuery or Snowflake). These prompts turn a question asked in Slack into a query and a chart.

Each prompt below is a Slack message. You paste it in the channel where the metrics get discussed, Claude queries the warehouse or reads the channel history and posts progress in that thread, and the result lands there too. The result is a chart with a short answer, returned once or on a schedule depending on the prompt.

## Check the channel's connections

Check that the channel has the connections below. Ask `@Claude what can you access from this channel?` to check; an admin can [add a connection](/docs/claude-tag/admins/add-connections) the channel is missing.

| Connection | Examples | Why it matters here |
| :- | :- | :- |
| Data warehouse | BigQuery, Snowflake | Required. Runs the queries behind each chart |

## Prompts to paste

### Chart a metric on demand

The thread is debating something a number would settle. Ask in the channel where the metrics get discussed.

```text wrap theme={null}
@Claude show signup growth by week for the last quarter, and explain the two dips people were debating above.
```

### Schedule a recurring metrics report

When the team checks the same numbers every morning, schedule the post. One message sets up the recurring report.

```text wrap theme={null}
@Claude every morning at 8, post yesterday's key metrics as a chart with a two-line summary of anything unusual.
```

Naming the format, here a chart plus two lines, keeps a recurring post scannable instead of letting it grow each day. To list or cancel scheduled work later, see [Manage standing work](/docs/claude-tag/users/proactivity#manage-standing-work).

### Chart from Slack alone

Charts don't require a connection, because channel history is data. It can chart request volume in a triage channel, or how long requests waited for a first reply.

```text wrap theme={null}
@Claude chart the volume of requests in this channel by week, and how long each waited for a first reply.
```

Anyone in the thread can ask for a different cut of the same data.

## Related resources

> [card] [Watch monitors and alerts](/docs/claude-tag/users/use-cases/watch-monitors)
>
> When the question is about systems, not metrics

> [card] [Set up routines](/docs/claude-tag/users/proactivity)
>
> Recurring reports

> [card] [Self-service data analytics](https://claude.com/blog/self-service-data-analytics-in-slack-how-anthropic-deploys-claude-tag-for-ad-hoc-questions)
>
> How Anthropic answers ad-hoc data questions in Slack with Claude