# Catch up
Source: https://claude.com/docs/claude-tag/users/use-cases/catch-up

Claude Tag summarizes Slack threads and channels on demand. See one-off recaps, a scheduled morning rollup of open threads, and what's waiting on you.

## How catch-up prompts work

Each prompt below is a Slack message. You paste it in any channel Claude is in, Claude reads the channel or thread history and posts progress in that thread, and the recap lands there too. The result is always a summary of what was said, returned once or every morning depending on the prompt.

## Check the channel's connections

This use case needs no connections; it works on Slack history alone. Ask `@Claude what can you access from this channel?` to check; an admin can [add a connection](/docs/claude-tag/admins/add-connections) the channel is missing.

## Prompts to paste

### Get a one-off recap

A thread ran to forty replies overnight, or you skipped a channel for a week. Ask for the catch-up you need.

```text wrap theme={null}
@Claude catch me up on this channel since Monday.
```

```text wrap theme={null}
@Claude what got decided in this thread, and what's still open?
```

```text wrap theme={null}
@Claude summarize what I missed last week, grouped by topic.
```

Each of these bounds the work with a time window, one thread, or a grouping, so the summary comes back in a shape you can check.

### Schedule a daily recap

If the first stretch of every morning goes to re-reading channels, schedule the recap instead. One message sets up a rollup that posts before you start the day.

```text wrap theme={null}
@Claude every weekday at 9am, post a summary of open threads in this channel and anything that looks like it's waiting on someone.
```

"Waiting on someone" makes the rollup surface actions, not just a recap of yesterday. To list or cancel scheduled work later, see [Manage standing work](/docs/claude-tag/users/proactivity#manage-standing-work).

## Related resources

> [card] [Turn threads into docs and tickets](/docs/claude-tag/users/use-cases/create-artifacts)
>
> When the catch-up should become an artifact

> [card] [Set up routines](/docs/claude-tag/users/proactivity)
>
> Scheduling and triggers