# Turn threads into docs and tickets
Source: https://claude.com/docs/claude-tag/users/use-cases/create-artifacts

Claude Tag turns a Slack discussion into the artifact you name. See replies you can send, decision docs, status memos, filed tickets, hosted web pages, page comments that reach Claude, and a capture-channel pattern.

## How artifact prompts work

An artifact here is a generated document, page, chart, or file Claude posts or links in the thread for the team to use, as opposed to a chat reply.

Each prompt below is a Slack message. You paste it in the thread or channel you want turned into something, Claude reads the discussion and posts progress in that thread, and the draft lands there too. What the draft is depends on the prompt, and each one below names the artifact it returns, like a decision doc, a customer reply, a filed ticket, a planning outline, or a hosted web page.

## Check the channel's connections

Check that the channel has the connections below. Ask `@Claude what can you access from this channel?` to check; an admin can [add a connection](/docs/claude-tag/admins/add-connections) the channel is missing.

| Connection | Examples | Why it matters here |
| :- | :- | :- |
| None | — | Works on Slack content alone |
| Issue tracking | Linear, Jira, Asana | Optional. Files tickets from the draft |

## Prompts to paste

### Draft from one thread

The thread settled the question, and what's missing is the doc, the customer reply, or the ticket. Name the artifact in the thread where the discussion happened.

```text wrap theme={null}
@Claude turn this thread into a one-page decision doc: what we decided, the options we rejected, and why.
```

```text wrap theme={null}
@Claude draft a reply I can send to the customer based on this discussion. Keep it under 150 words.
```

```text wrap theme={null}
@Claude file this thread as a ticket, assign it to the owner we discussed above, and post the link here.
```

Name the format and the length; "a doc" gets you a guess, "a one-pager with a decision section" gets you the artifact.

### Ask for a hosted page

When the deliverable is a page people open, like a dashboard or a status page, ask for one. Claude publishes it as a web page hosted on claude.ai, posts the link in the thread, and updates it when you ask in the same thread.

```text wrap theme={null}
@Claude build a status page from the open items in this channel and post the link here.
```

Anyone with access to this channel can open the page; [artifact visibility](/docs/claude-tag/concepts/security-and-data#artifact-visibility) covers the access model.

### Comment on the page to ask for changes

After Claude publishes a page from a channel or a thread, it keeps watching that page for comments. Open the page, start a comment on the part you want changed, and send the comment with **Send to Claude** or mention `@claude` in it. The comment reaches the Claude session behind the Slack thread that published the page, even if that thread has been quiet for a while. Claude answers in the comment thread on the page, in the Slack thread, or both, and when the comment asks for a change, it edits the page and publishes the update to the same link, so everyone with the page open sees it.

```text wrap theme={null}
@claude the churn figure in the summary table is from July. Pull the August number and update the chart to match.
```

Anyone who can open the page can comment on it, and anyone who can post in the source Slack channel can send a comment to Claude. To stop comments on a page from reaching Claude, ask Claude in the Slack thread to stop watching that page.

Comments reach Claude on pages it published from a channel or from a thread in a channel. For a page Claude published in a direct message, or an artifact you published from your own Claude Code session and linked in Slack, ask for changes in the conversation where the page was made. If a comment you sent goes unanswered, ask in the Slack thread. A message there reaches Claude whether or not it is still watching the page, and Claude can pick the page back up from the link it posted.

### Keep a capture channel

Planning inputs arrive over a month, not in one sitting. Forward messages and ideas to one channel as you find them, then ask for a synthesis when you need the artifact.

```text wrap theme={null}
@Claude go through everything posted in this channel this month and synthesize it into an outline for the planning doc.
```

## Related resources

> [card] [Catch up](/docs/claude-tag/users/use-cases/catch-up)
>
> When you need the summary, not the artifact

> [card] [Good habits](/docs/claude-tag/users/good-habits)
>
> How to specify outputs that come back right