# Find answers in your docs
Source: https://claude.com/docs/claude-tag/users/use-cases/find-answers

Claude Tag finds answers in connected docs and replies in the thread. See policy lookups, runbook checks, prior decisions, and answers from the Slack channel alone.

## How answer-finding prompts work

Each prompt below is a Slack message. You paste it in the channel where the question came up, Claude searches the connected docs or the channel history and posts progress in that thread, and the answer lands there too. The result is always an answer with the source it came from, so you can open what it read.

## Check the channel's connections

Check that the channel has the connections below. Ask `@Claude what can you access from this channel?` to check; an admin can [add a connection](/docs/claude-tag/admins/add-connections) the channel is missing.

| Connection | Examples | Why it matters here |
| :- | :- | :- |
| Knowledge and docs | Google Drive, Notion, Confluence | Required to search those sources; channel-history-only answers need none. Searches the docs the answers live in |

## Prompts to paste

### Look up a policy

A customer asks about data retention and you need the policy, not a recollection. Ask where the question comes up.

```text wrap theme={null}
@Claude what's our policy on data retention, and which doc says so?
```

Asking for the doc keeps the answer checkable, since you can open what it read.

### Check a named document

Launch is close and you need to know whether the plan covers the EU rollout, without re-reading it. Point it at the document and the question.

```text wrap theme={null}
@Claude does the launch plan cover the EU rollout? Quote the relevant section if it's there.
```

"Quote the relevant section" turns a yes/no into evidence.

### Find the latest version

The pricing deck gets recreated every quarter, and the link you saved is two versions old. Ask for the current one.

```text wrap theme={null}
@Claude find the latest pricing deck and post where it lives.
```

### Answer from the channel alone

Without any connection, Claude can still answer from the channel's own history.

```text wrap theme={null}
@Claude what did this channel decide about the retention policy, and when?
```

Answers come from this channel's history and [memory](/docs/claude-tag/users/memory).

## Related resources

> [card] [Catch up](/docs/claude-tag/users/use-cases/catch-up)
>
> The same mechanism pointed at "what did I miss"

> [card] [What Claude Tag remembers](/docs/claude-tag/users/memory)
>
> How channel knowledge accumulates