# Fix bugs
Source: https://claude.com/docs/claude-tag/users/use-cases/fix-bugs

Claude Tag takes a bug report from Slack to a draft pull request. See reproducing the issue, watching a bug channel, root-cause digs, and following CI to green.

## How bug-fix prompts work

This page is for engineering teams. A pull request is a proposed code change opened for review; Claude opens them under its own GitHub identity, so they appear in your review queue like any other pull request.

Each prompt below is a Slack message. You paste it in the channel or thread where the bug lives, Claude works on it in an isolated workspace and posts progress in that thread, and the result lands there too. What the result is depends on the prompt, and each one below says what it returns, like a draft pull request, a root-cause writeup, or a standing watch that triages new reports as they arrive. Anything it opens on GitHub is authored by the Claude GitHub App.

## Check the channel's connections

Check that the channel has the connections below. Ask `@Claude what can you access from this channel?` to check; an admin can [add a connection](/docs/claude-tag/admins/add-connections) the channel is missing.

| Connection | Examples | Why it matters here |
| :- | :- | :- |
| Code | GitHub | Required. Reads the repo and opens draft pull requests |

## Prompts to paste

### Fix a reported bug

A bug report arrives with reproduction steps and nobody free to take it. This gets you a draft pull request with the fix, linked back to the thread. Name the repository in the prompt so it's cloned before work starts.

```text wrap theme={null}
@Claude in acme/data-pipeline, reproduce the bug in this thread, fix it, and open a draft PR. Done means CI is green and the PR links back here.
```

The done definition, CI green and the PR linking back, gives the session a finish line it can check itself against.

The pull request appears under the Claude GitHub App and links back to the Slack thread it came from. See [how agent identity works](/docs/claude-tag/concepts/agent-identity#agent-access).

### Move a bug report to the owning team's channel

A report that landed in a general channel belongs with the team that owns the code. Fork the thread into their channel and put the fix prompt in the fork, so the owners see the work as it happens and the original thread gets a link to follow.

```text wrap theme={null}
@Claude !fork #data-platform in acme/data-pipeline, reproduce the bug described in the linked thread, fix it, and open a draft PR. Done means CI is green and the PR links back here.
```

Both channels must be public, and you and Claude must both be in the target. See [Fork a thread](/docs/claude-tag/users/commands#fork-a-thread).

### Watch a bug channel

Reports arrive faster than the team triages them. The standing form watches the channel and opens drafts for anything reproducible.

```text wrap theme={null}
@Claude when a bug report lands in this channel, try to reproduce it. If you can, open a draft PR and tag the area owner; if you can't, reply with what you tried.
```

With the if/can't branch, every report gets a reply, either a draft or a list of what was tried. To list or cancel scheduled work later, see [Manage standing work](/docs/claude-tag/users/proactivity#manage-standing-work).

### Diagnose a failure without a fix

Not every failure needs a pull request. Ask for the diagnosis alone, and the decision about what to do with it stays with the team.

```text wrap theme={null}
@Claude why is this failing? Trace it to a cause and post what you find — diagnosis only, no fix.
```

Naming the deliverable, a cause rather than a patch, keeps the session from jumping ahead to code changes nobody asked for.

### See a pull request through CI

Once a pull request exists, one Claude opened or one a person did, Claude can watch it instead of you refreshing the page. It subscribes to that pull request and posts when CI status changes.

```text wrap theme={null}
@Claude watch PR #482 in acme/data-pipeline. When CI finishes, post the result here, and tag me if anything failed.
```

"Tag me if anything failed" is the filter. Green runs land quietly in the thread, and only a failure interrupts you.

For repository conventions that should hold across every session that touches the code, like where files go or what a pull request must include, see [Make repo conventions stick](/docs/claude-tag/users/good-habits#teach-claude-something-that-sticks).

## Related resources

> [card] [Watch monitors and alerts](/docs/claude-tag/users/use-cases/watch-monitors)
>
> Catching the problem before the bug report

> [card] [Good habits](/docs/claude-tag/users/good-habits)
>
> Definitions of done for code tasks