# Claude Tag for marketing teams
Source: https://claude.com/docs/claude-tag/users/use-cases/marketing-team

Claude Tag recipes for marketing teams in Slack. See policy answers in an intake channel, campaign channel recaps and send-ready drafts, lead and campaign state from the CRM, a weekly metrics digest, and brand voice rules saved to channel memory.

## How marketing prompts work

This page is for marketing teams. The recipes below run in the channels where marketing work already happens, like an intake channel where other teams post requests, a campaign channel during a launch, and the channel where lead numbers get discussed.

Each prompt below is a Slack message. You paste it in the channel where that work lives, Claude posts progress in that thread, and the result lands there too. What you get depends on the prompt, and each recipe names it, like an answer with the doc it came from, a channel recap, a send-ready draft, a list of CRM records, or a scheduled digest.

## Check the channel's connections

Check that the channel has the connections below. Ask `@Claude what can you access from this channel?` to check; an admin can [add a connection](/docs/claude-tag/admins/add-connections) the channel is missing. Each recipe below names the connection it uses.

| Connection | Examples | Why it matters here |
| :- | :- | :- |
| None | — | Recaps, drafts, and brand voice rules work on Slack content alone |
| Knowledge and docs | Google Drive, Notion, Confluence | Answers policy and process questions from the docs where they're written |
| Go-to-market | HubSpot, Salesforce | Reads CRM records, like contacts, leads, and deals |
| Data warehouse | BigQuery, Snowflake | Runs the queries behind the metrics digest |

## Prompts to paste

### Answer policy questions in an intake channel

Other teams bring marketing their process questions, like whether the company can sponsor an event, who approves a use of the logo, and who owns customer stories. When the answers are written in the team's connected docs, Claude can answer each request in the thread where it was asked.

```text wrap theme={null}
@Claude a vendor asked us to sponsor their conference. What's our sponsorship policy, and which doc says so?
```

Asking for the doc keeps the answer checkable, since you can open what it read.

To answer requests as they arrive instead of prompting each time, give the channel a standing role:

```text wrap theme={null}
@Claude remember for this channel: when someone tags you on a request, answer it from the brand guidelines and the marketing process docs, name the doc you used, and route anything the docs don't cover to the right owner with a one-line summary.
```

"Remember for this channel" saves the role to [channel memory](/docs/claude-tag/users/memory), so it applies to everyone's threads, not just yours. [Triage requests](/docs/claude-tag/users/use-cases/triage-requests) adds a weekly rollup that also sweeps posts that never tagged Claude.

Some questions have no doc to cite, and a person on the team answers in the thread. When that answer will come up again, tell Claude to save it:

```text wrap theme={null}
@Claude remember for this channel: conference sponsorships are capped at $5,000, and the events lead approves each one.
```

The next person who asks gets the answer from channel memory instead of waiting for the team. When the policy changes, ask `@Claude what do you remember about this channel?` and tell it to update the entry.

### Recap a campaign channel and draft from it

During a launch, a campaign channel fills with decisions, status updates, and copy changes faster than anyone can read them all. Ask for a recap bounded by a time window, and when a thread settles what an announcement should say, ask for the draft in that thread.

```text wrap theme={null}
@Claude catch me up on this channel since Monday: what got decided, what's still open, and anything waiting on marketing.
```

The time window bounds the recap, so it comes back in a shape you can check.

```text wrap theme={null}
@Claude turn this thread into an announcement draft I can send to the customer list. Keep it under 200 words and match the messaging doc linked above.
```

Name the format, the length, and the source the draft should match. The same prompt shape produces a decision doc or a status memo; [Turn threads into docs and tickets](/docs/claude-tag/users/use-cases/create-artifacts) lists the variants.

### Check lead and campaign state in the CRM

A lead is a prospect record in a CRM like HubSpot or Salesforce, created when someone responds to a campaign. When the channel is debating whether a campaign's leads are moving, ask the question against those records.

```text wrap theme={null}
@Claude which leads from last month's webinar campaign still have no owner, and how long has each been waiting?
```

Asking how long each has waited tells you which lead to chase first.

```text wrap theme={null}
@Claude compare the leads the June campaign created against the ones that reached a queue, and post which ones stalled and at what stage.
```

The reply lists the stalled records and the stage where each stopped. The [HubSpot connection](/docs/claude-tag/admins/connections/hubspot) is created with read scopes, so prompts in this channel pull records and don't change them. For account questions, pre-call briefs, and a pipeline digest, see [Pull deal and account state](/docs/claude-tag/users/use-cases/pull-deal-state).

### Schedule a weekly campaign metrics digest

When the team checks the same campaign numbers at the start of every week, schedule the post instead of asking each time. One message sets up the recurring report, and it needs a data warehouse connection to run the queries.

```text wrap theme={null}
@Claude every Monday at 9am Eastern, post last week's campaign metrics as a chart: signups by campaign, week-over-week change, and a two-line note on anything unusual.
```

Name the timezone in the message, since schedules run in UTC. To list or cancel scheduled work later, see [Manage standing work](/docs/claude-tag/users/proactivity#manage-standing-work).

### Save brand voice rules to channel memory

Claude follows the tone and terminology rules saved to a channel's memory, so a rule saved once applies to every later draft in that channel.

```text wrap theme={null}
@Claude remember for this channel: headlines use sentence case, "sign up" is the verb and "signup" is the noun, and the product is never called a platform.
```

Keep saved entries short, since long entries crowd out everything else. For a full style guide, link the document in the channel or store it in a connected tool Claude can read, instead of re-describing its contents in memory. [What Claude Tag remembers](/docs/claude-tag/users/memory) covers how to check and correct what's saved.

## Related resources

> [card] [Pull deal and account state](/docs/claude-tag/users/use-cases/pull-deal-state)
>
> The full set of go-to-market prompts

> [card] [Set up routines](/docs/claude-tag/users/proactivity)
>
> How the scheduled digest runs, and more recipes