# Pull deal and account state
Source: https://claude.com/docs/claude-tag/users/use-cases/pull-deal-state

Claude Tag pulls account and deal state into the Slack channel. See in-thread account answers, pre-call briefs, and a scheduled weekly pipeline digest.

## How deal-state prompts work

This page is for sales and customer-success teams. A deal (also called an opportunity) is a sales prospect tracked in a CRM like Salesforce or HubSpot; an account is a customer record. These prompts pull that state into the Slack channel where the team discusses it.

Each prompt below is a Slack message. You paste it in the account or deal channel, Claude pulls from the connected CRM and the channel discussion and posts progress in that thread, and the result is posted in that thread. What you get depends on the prompt, and each one below names it, like one account's state, a pre-call brief, or a scheduled pipeline digest.

## Check the channel's connections

Check that the channel has the connections below. Ask `@Claude what can you access from this channel?` to check; an admin can [add a connection](/docs/claude-tag/admins/add-connections) the channel is missing.

| Connection | Examples | Why it matters here |
| :- | :- | :- |
| Go-to-market | Salesforce, HubSpot, Gong | Required. Pulls account and deal records |

## Prompts to paste

### Check one account's state

The reply lists last activity, open items, and who owns the next step for the named account.

```text wrap theme={null}
@Claude what's the state of the Acme renewal? Last activity, open items, and who owns the next step.
```

### Find stalled deals

The reply lists deals stuck at the named stage and how long each has been there.

```text wrap theme={null}
@Claude which deals are stuck in stage 3, and how long has each been there?
```

"How long has each been there" is the actionable half. Aging tells you which deal to work first.

### Get a pre-call brief

The brief pairs what's in the system with what was discussed in the channel.

```text wrap theme={null}
@Claude brief me on Initech before my 2pm: account history, recent activity, and anything discussed in this channel lately.
```

### Schedule a weekly digest

One message sets up a standing digest posted to the team channel every Monday.

```text wrap theme={null}
@Claude every Monday at 9am, post a pipeline digest: deals that moved stage last week, deals stalled more than two weeks, and renewals due in the next 30 days.
```

The three lines cover what moved, what's stuck, and what's coming due, so the digest reads the same way every Monday. To list or cancel scheduled work later, see [Manage standing work](/docs/claude-tag/users/proactivity#manage-standing-work).

## Related resources

> [card] [Answer data questions](/docs/claude-tag/users/use-cases/answer-data-questions)
>
> When the question is metrics, not accounts

> [card] [Set up routines](/docs/claude-tag/users/proactivity)
>
> Scheduled digests