# Review documents against a checklist
Source: https://claude.com/docs/claude-tag/users/use-cases/review-documents

Claude Tag reviews documents in a connected tool against a checklist or policy and posts findings in the thread. See single-document checks, batch reviews, filing lists, comparisons with past reviews, and a scheduled weekly sweep.

## How document-review prompts work

Each prompt below is a Slack message. You paste it in the channel where the review belongs, Claude reads the documents and the criteria from the connected tool and posts progress in that thread, and the findings land there too. The criteria can be whatever your team already uses, like a checklist, a policy document, or a filing list.

Read the findings before you act on them, in proportion to what's at stake. If a finding needs checking, ask Claude to show its work in the same thread.

## Check the channel's connections

Check that the channel has the connections below. Ask `@Claude what can you access from this channel?` to check; an admin can [add a connection](/docs/claude-tag/admins/add-connections) the channel is missing.

| Connection | Examples | Why it matters here |
| :- | :- | :- |
| Knowledge and docs | Google Drive, Notion, Confluence | Required. Claude reads the documents under review, and the checklist or policy they're checked against, from these tools |

Claude can reach only what the connected account can see in that tool. If a document is missing from a review, ask an admin to [share it with the connected account](/docs/claude-tag/admins/add-connections#limit-access-to-specific-resources).

## Prompts to paste

### Review one document against a checklist

A draft is ready to go out, and it has to pass the team's checklist first. Name the document and the checklist in the channel where the review is happening.

```text wrap theme={null}
@Claude review the launch announcement doc against the review checklist, and post one finding per item: met, not met, or unclear, plus the section you based each call on.
```

Asking for the section keeps each finding checkable, since you can open what it read.

### Review a batch against a policy

A quarter's worth of vendor documents landed in one folder, and each needs the same check. Name the folder and the policy.

```text wrap theme={null}
@Claude go through each document in the vendor-docs folder and check it against the data-handling policy. Post a table with one row per document: what it covers, what's missing, and anything unclear.
```

One row per document bounds the work, so the review comes back in a shape you can check.

### Work through a filing list

Your team keeps a list of filings to check, and each item needs a verdict by the end of the week. Point Claude at the list and where the filings live.

```text wrap theme={null}
@Claude work through this week's filing list in the shared folder. For each item, find the matching filing, check it against the list's criteria, and post its status and what's missing.
```

Naming both the list and the folder scopes the search to the documents that matter.

### Compare with the last review

A revised draft is in, and you need to know whether it fixes what the last review flagged.

```text wrap theme={null}
@Claude review the updated vendor agreement against the checklist, then compare with what the review in this channel found last month and post what changed.
```

Naming the timeframe matters, since Claude looks back by listing this channel's earlier sessions and reading them.

### Schedule a recurring review

New documents arrive every week, and the same check applies to each. Schedule the review instead of asking each time.

```text wrap theme={null}
@Claude every Monday at 9am Pacific, check the shared folder for documents added in the past week, review each against the review checklist, and post the findings here.
```

Include the timezone in the message, since schedules run in UTC. To list or cancel scheduled work later, see [Manage standing work](/docs/claude-tag/users/proactivity#manage-standing-work).

Keep the checklist as a document Claude can read, in the connected tool or linked in the channel, rather than re-describing its contents in [channel memory](/docs/claude-tag/users/memory).

## Related resources

> [card] [Find answers in your docs](/docs/claude-tag/users/use-cases/find-answers)
>
> The same connections pointed at a single question

> [card] [Set up routines](/docs/claude-tag/users/proactivity)
>
> How the recurring review runs on a schedule