# Track projects and chase approvals
Source: https://claude.com/docs/claude-tag/users/use-cases/track-projects

Claude Tag posts project digests no one has to compile. See standing status updates and follow-ups on contracts, design reviews, and pull requests until they close.

## How project-tracking prompts work

This page is for anyone running a project from a Slack channel: pulling status, chasing approvals, and posting digests so the team doesn't have to ask.

Each prompt below is a Slack message. You paste it in the project channel, Claude reads channel history and any connected trackers and posts progress and the result in that thread. What you get depends on the prompt, and each one below names it, like a one-time status digest, a scheduled daily digest, or a follow-up that runs until an approval lands.

## Check the channel's connections

Check that the channel has the connections below. Ask `@Claude what can you access from this channel?` to check; an admin can [add a connection](/docs/claude-tag/admins/add-connections) the channel is missing.

| Connection | Examples | Why it matters here |
| :- | :- | :- |
| Issue tracking | Linear, Jira, Asana | Optional. Adds tracker state to digests; without it, digests draw from channel history only |
| Code | GitHub | Optional. Checks PR and review state |

## Prompts to paste

### Get a one-time status update

The reply pulls status spread across days of channel scroll into one digest. Ask in the project channel.

```text wrap theme={null}
@Claude where are we on the migration? What's blocked and on whom?
```

The digest comes back in the thread with what moved, what's blocked, and on whom, built from channel history plus any connected trackers.

### Schedule a daily project digest

One message sets up a digest that posts every weekday.

```text wrap theme={null}
@Claude every weekday at 5pm, post a project digest: what moved today, what's blocked, and what hasn't been touched in three days.
```

Name the format in the prompt, like the three sections here, so every digest comes back in the same readable shape. "Hasn't been touched in three days" is a number, so stalled work surfaces itself instead of depending on someone's sense of what counts as stale. To list or cancel scheduled work later, see [Manage standing work](/docs/claude-tag/users/proactivity#manage-standing-work).

### Chase an approval

A contract sits with legal, a design review has no comments, a pull request waits on a reviewer. Claude can follow any of them until they close. It nudges when the review stalls and posts when the state changes.

```text wrap theme={null}
@Claude every weekday, check the design review discussed in this thread. If it's gone two weekdays with no reviewer reply, nudge them here; when an approval lands, post that it's done. Done means approved, not just commented on.
```

Define what "done" includes; see [the babysit caution](/docs/claude-tag/users/good-habits#give-every-task-a-definition-of-done).

Code approvals need the code connection. Scheduled follow-ups on repositories use that same GitHub connection, with nothing extra to set up.

## Related resources

> [card] [Set up routines](/docs/claude-tag/users/proactivity)
>
> Schedules and event triggers

> [card] [Good habits](/docs/claude-tag/users/good-habits)
>
> Definitions of done that close threads