# Triage requests
Source: https://claude.com/docs/claude-tag/users/use-cases/triage-requests

Claude Tag triages a Slack request channel with two setup messages. See in-thread answers, duplicate flags, owner routing, weekly theme rollups, optional ticket filing, and runbooks of standing answers.

## How triage prompts work

This page is for any team with an intake channel, like #ask-it, #design-requests, or #legal-help, where people post questions and someone has to route or answer each one.

The two prompts below are Slack messages you paste in the request channel, in order. Together they set up a standing role: when someone tags `@Claude` on their request, it replies in-thread, answering what it can, flagging duplicates, and routing the rest. The weekly rollup lands as a top-level post in the same channel and sweeps anything that wasn't tagged.

## Check the channel's connections

Check that the channel has the connections below. Ask `@Claude what can you access from this channel?` to check; an admin can [add a connection](/docs/claude-tag/admins/add-connections) the channel is missing.

| Connection | Examples | Why it matters here |
| :- | :- | :- |
| None | — | Works on Slack content alone |
| Knowledge and docs | Google Drive, Notion | Optional. Reads a [runbook](#give-claude-a-runbook-of-standing-answers) or past decisions the team keeps in a doc |
| Issue tracking | Linear, Jira | Optional. Files routed items as tickets |

## Prompts to paste

Add Claude to the channel with `/invite @Claude` if it isn't there, then two messages set it up.

**1. Give the channel a standing role**

```text wrap theme={null}
@Claude remember for this channel: when someone tags you on a request, check whether it duplicates something already reported, answer it directly if the answer exists, and otherwise route it to the right owner with a one-line summary. Track recurring themes.
```

"Remember for this channel" saves the role to [channel memory](/docs/claude-tag/users/memory), so it applies to everyone's threads, not just yours. Tell requesters to include `@Claude` when they post; pin the convention or add it to the channel topic.

**2. Add a weekly rollup so nothing is missed**

```text wrap theme={null}
@Claude every Friday at 3pm, post a summary of this week's requests: how many, top themes, and anything still unrouted, including posts that didn't tag you.
```

"Including posts that didn't tag you" turns the recap into a sweep, so requests that arrived without a mention are still caught. To list or cancel scheduled work later, see [Manage standing work](/docs/claude-tag/users/proactivity#manage-standing-work).

Answers draw on what the channel has already settled, meaning its [memory](/docs/claude-tag/users/memory) and its own past threads, and routing gets more accurate as corrections land in channel memory.

## Hand a request to the team that owns it

When a request belongs to another team, fork its thread into that team's channel from inside the thread. Claude starts a new thread there with the request as background and leaves a link in the original thread, so the requester can follow the work without being re-asked for details.

```text wrap theme={null}
@Claude !fork #payments-eng take this request: the reporter needs refunds on partial orders, and their screenshots and the duplicate check are in the linked thread.
```

The channel you name must be public, with both you and Claude in it. See [Fork a thread](/docs/claude-tag/users/commands#fork-a-thread) for the other rules.

## Give Claude a runbook of standing answers

When people keep posting the same questions in a channel, give Claude the team's settled answers instead of leaving it to derive an answer from the channel's history each time. A runbook is the team's own document of those answers, kept in whatever form the team already uses, such as a Google Doc. It can say which requests have a standard answer, which route to an owner, and which the team answers itself.

To have Claude answer from the runbook, put the standing guidance in the **Channel instructions** field on the channel's [Configure page](/docs/claude-tag/users/good-habits#configure-claude-for-a-channel). The field needs no connection, and a short runbook can go in it whole. Claude [reads a channel's untagged messages and replies to some of them on its own](/docs/claude-tag/users/when-claude-responds), so name the cases to leave alone as explicitly as the answers.

For a runbook kept as a document, Claude can read it when an admin has [connected the app that holds it](/docs/claude-tag/admins/add-connections) and the connection's account can see the document. The instruction then points at the document:

```text wrap theme={null}
Answer requests in this channel from the team's triage runbook: <link to the runbook doc>. Read it before answering. If a request isn't covered there, mention <your on-call person's handle> so they can pick it up.
```

The team keeps editing the document where it already lives, and the instruction reaches every new session in the channel.

A team that wants each change reviewed as a pull request can keep its runbook as a skill in a [skills repository](/docs/claude-tag/admins/skills-repo), a git repository an Owner registers and attaches to the channel; a merged pull request syncs the update to your organization automatically, and anyone in the channel can ask Claude to draft that pull request.

When an answer changes, update the runbook where it lives. Edit the document, edit and save the **Channel instructions** field, or merge a pull request in the repository. However you ship the update, check the changed answer in a fresh thread. A thread already underway keeps the instructions and skills it started with.

## Related resources

> [card] [Set up routines](/docs/claude-tag/users/proactivity)
>
> How the weekly rollup runs on a schedule

> [card] [What Claude Tag remembers](/docs/claude-tag/users/memory)
>
> How the standing role persists and improves