# Watch monitors and alerts
Source: https://claude.com/docs/claude-tag/users/use-cases/watch-monitors

Claude Tag watches dashboards and alert channels so you see one line per issue. See scheduled checks, alert investigation before anyone asks, and the prompts to set both up.

## How monitor-watch prompts work

This page is for operations and on-call teams. A monitor is an automated check in a tool like Datadog or PagerDuty that fires an alert when a metric crosses a threshold. These prompts have Claude check those dashboards or investigate alerts as they arrive.

Each prompt below is a Slack message. You paste it in the channel that receives the alerts, Claude checks the connected dashboards or investigates the alert and posts progress in that thread, and the findings land there too. What comes back depends on the prompt, and each one below names it, like a scheduled one-line-per-service check, a single alert's diagnosis, or a standing watch that posts only changes.

## Check the channel's connections

Check that the channel has the connections below. Ask `@Claude what can you access from this channel?` to check; an admin can [add a connection](/docs/claude-tag/admins/add-connections) the channel is missing.

| Connection | Examples | Why it matters here |
| :- | :- | :- |
| Monitoring | Datadog, Sentry, PagerDuty | Required. Reads dashboards and alert state |

## Prompts to paste

### Schedule a recurring dashboard check

One message sets up a standing check that posts every morning, one line per service.

```text wrap theme={null}
@Claude every morning at 7, check the service dashboards and post one line per service: green, or what's off and since when.
```

Name the output format in the schedule, like "one line per service" above, so every post reads the same way. To list or cancel scheduled work later, see [Manage standing work](/docs/claude-tag/users/proactivity#manage-standing-work).

### Investigate a single alert

Reply in the thread the alert landed in for a first pass at diagnosis. The prompt names what diagnosis means here and where to put the result.

```text wrap theme={null}
@Claude investigate this alert: when it started, what changed around then, and what you'd look at first. Post findings here.
```

"When it started, what changed around then" points the work at diagnosis, and "post findings here" keeps the trail in the thread for whoever picks it up.

### Start the diagnosis before anyone asks

Set this up as a routine to get both: a scheduled check against the last known state, and an investigation kicked off for any change. The routine posts only when something changed, not on every check.

```text wrap theme={null}
@Claude every two hours, check the alerting dashboard against its last state. For anything new, post when it started, what changed around then, and what to look at first.
```

## Keep known false alarms out of Claude's checks

Open the channel's [**Configure** page](/docs/claude-tag/users/good-habits#configure-claude-for-a-channel). In the **Channel instructions** field, list the alerts your team already treats as false alarms, so Claude skips them.

## Related resources

> [card] [Fix bugs](/docs/claude-tag/users/use-cases/fix-bugs)
>
> When the investigation should end in a pull request

> [card] [Set up routines](/docs/claude-tag/users/proactivity)
>
> Schedules and event triggers

> [card] [Claude on call](https://claude.com/blog/ai-ci-cd-on-call)
>
> How Anthropic runs Claude as first responder for CI/CD failures

> [card] [On-call kit](https://github.com/anthropics/oncall-kit)
>
> Reference playbooks, templates, and guided setup for an on-call channel