# Work with your GitHub repositories
Source: https://claude.com/docs/claude-tag/users/use-cases/work-with-github

Claude Tag works with your GitHub repositories from Slack: answer questions in-thread, subscribe to pull requests, and hand back chores as draft pull requests.

## How GitHub prompts work

This page is for engineers and anyone else with questions a repository can answer. Claude works with the GitHub repositories an admin granted for the channel. It reads the code to answer questions, watches pull requests you name, and hands back changes as draft pull requests.

Each prompt below is a Slack message. Paste it in the channel or thread where the question lives. Claude clones the repository into an isolated workspace, posts progress in that thread, and delivers the result there too.

Name the repository in the first message. A session starts with no repositories checked out and clones one when the request names it. Anything Claude opens on GitHub is authored by the Claude GitHub App, so it appears in your review queue like any other pull request.

> [!NOTE]
>
> An admin [grants a repository to the channels that need it](/docs/claude-tag/admins/attach-to-scope), and questions about the code work only in those channels. By default anyone in those channels can ask, and an admin can [restrict who can use Claude](/docs/claude-tag/admins/restrict-access#control-who-can-invoke-claude-tag).

## Check the channel's connections

Check that the channel has the connection below. Ask `@Claude what can you access from this channel?` and the reply also lists which repositories the channel can reach. An admin can [add a connection](/docs/claude-tag/admins/add-connections) the channel is missing.

| Connection | Examples | Why it matters here |
| :- | :- | :- |
| Code | GitHub | Required. Reads granted repositories and opens draft pull requests |

The GitHub connection is what lets Claude clone a repository. For GitLab, an admin [connects it with an access token](/docs/claude-tag/admins/connections/gitlab), and Claude reads projects, manages issues, and comments on merge requests through the GitLab API.

If Claude replies that a repository isn't configured, the repository wasn't granted for this channel. An admin can [verify GitHub access](/docs/claude-tag/admins/configure-github#verify-github-access). After the grant changes, start a fresh thread and name the repository in the first message.

## Prompts to paste

### Answer a repository question without interrupting the author

A question about how the code behaves arrives in the channel, and the person who wrote it is away. Claude clones the repository, reads the code, and posts the answer in the thread.

```text wrap theme={null}
@Claude in acme/data-pipeline, how does the export retry logic decide when to give up? Name the files involved.
```

Asking for the files involved attaches proof to the answer, so anyone in the thread can open them and check.

Investigation questions work the same way: when a behavior last changed, in which commit, and who to ask about it.

```text wrap theme={null}
@Claude in acme/data-pipeline, did the export retry behavior change recently? Find the commit that changed it, when it landed, and who wrote it.
```

The clone carries the repository's full commit history, so history questions get answered from the same checkout as code questions. If the repository keeps a `CODEOWNERS` file, questions about who owns a path read from it too.

### Stop refreshing a pull request

Your work is blocked on a pull request a teammate opened, and the only way to know it moved is to keep checking the page. Claude subscribes to the pull request and posts in the thread when it updates, whether Claude opened it or a person did.

```text wrap theme={null}
@Claude subscribe to PR #519 in acme/data-pipeline, the schema migration. When CI finishes or a review arrives, post here, and tag me if anything failed.
```

Claude reads the pull request's workflow runs and logs, so the post says whether checks passed or failed. To list or cancel a subscription later, see [Manage standing work](/docs/claude-tag/users/proactivity#manage-standing-work). Because the prompt asks for a tag only on failure, passing runs post to the thread without notifying you.

### Hand off the change you keep postponing

Small, well-understood changes sit on the list for weeks because they never become urgent. Docs drift from the code, a config key keeps its old name, a dependency stays a version behind. Describe one in a message, and it comes back as a draft pull request linked to the thread.

```text wrap theme={null}
@Claude in acme/data-pipeline, the CSV export docs still describe the old date format. Update them to match the code and open a draft PR. Done means CI is green and the PR links back here.
```

Writing a [definition of done](/docs/claude-tag/users/good-habits#give-every-task-a-definition-of-done) into the task lets the session check its own work. The change comes back as a draft pull request in your review queue, opened under Claude's own GitHub identity.

### Triage a suspected bug where the report arrives

A report arrives in the feedback channel, and nobody knows yet whether it's a bug. Claude investigates the repository and either explains the behavior or opens a draft fix.

```text wrap theme={null}
@Claude a user reports that exports drop rows with empty dates. In acme/data-pipeline, is that a bug or intended behavior? If it's a bug, open a draft PR with a fix; if it's intended, explain here what the code does.
```

Because the prompt asks for either a fix or an explanation, the thread gets an answer even when the behavior turns out to be intended. For more prompts that start from a bug report, see [Fix bugs](/docs/claude-tag/users/use-cases/fix-bugs).

### Hand off a change and follow its pull request in one message

You can combine the earlier recipes in a single message. The prompt below hands off a change, sets the definition of done, and asks Claude to subscribe to the pull request it opens.

```text wrap theme={null}
@Claude in acme/data-pipeline, the deprecation warnings in the export module still reference the removed legacy-dates option. Remove the stale warnings and open a draft PR. Done means CI is green and the PR links back here. Then subscribe to your own PR, and when CI finishes or a review arrives, post here and tag me if anything failed.
```

Claude opens the draft and then follows it the way it follows any pull request, because subscriptions work the same whether Claude opened the pull request or a person did. CI results and review activity arrive as posts in the thread, so you open GitHub only to review the finished change.

### Act on review comments and CI failures

Claude can watch a pull request and address CI failures, review comments, and change requests as they come in, until the pull request is ready to merge. You approve and merge.

```text wrap theme={null}
@Claude watch your PR #562 in acme/data-pipeline. When CI fails, fix it and push. When a review comment arrives, address it and push. Post here after each push saying what changed and why. Done means CI is green and every comment is addressed. I do the approving and merging.
```

> [!WARNING]
>
> If you don't want Claude to merge pull requests, turn on branch protection rules that restrict who can merge. These rules apply to Claude too. Claude can't approve a pull request it opened, but the person who asked for it can; to require a second approver, see [Require a second approval on Claude's pull requests](/docs/claude-tag/admins/configure-github#require-a-second-approval-on-claude%E2%80%99s-pull-requests). Also write "I do the approving and merging" into the task, as the example does. The task wording states your intent, but it's an instruction Claude can lose track of, not a control. The branch protection rule is what enforces it.

Ask for a post after each push so you can follow the pull request from the thread instead of opening GitHub.

## Repository instructions in CLAUDE.md

If your repository has conventions Claude should follow, such as file layout, pull request labels, or dependencies to install, add them to a `CLAUDE.md` file at the repository root. When Claude clones the repository into a session, its `CLAUDE.md`, `.claude/CLAUDE.md`, and `.claude/rules/*.md` files load on the next turn, so the guidance arrives without further prompting. Skills in the repository's `.claude/skills/` folder also load, so Claude can use them in sessions that have the repository. Anyone with repository write access can edit these files, and they reach every session that works in that repository, from any channel.

Each session runs in an isolated sandbox with a standard set of preinstalled tools. Two threads are two sessions with two separate sandboxes. If the repository needs a tool that the standard set doesn't include, such as a language runtime or a database client, add the install commands to `CLAUDE.md`, and Claude [runs them when its work needs them](/docs/claude-tag/admins/configure-github#install-project-dependencies).

> [!NOTE]
>
> A `CLAUDE.md` is guidance rather than a gate. If a pull request must carry a label or pass a check, make that a repository rule. For where `CLAUDE.md` sits among channel memory, channel instructions, and skills, see [Teach Claude something that sticks](/docs/claude-tag/users/good-habits#teach-claude-something-that-sticks).

## Related resources

> [card] [Fix bugs](/docs/claude-tag/users/use-cases/fix-bugs)
>
> Prompts to fix a reported bug, watch a bug channel, and more

> [card] [Set up routines](/docs/claude-tag/users/proactivity)
>
> Pull request subscriptions and other standing work