# Work from your own channel
Source: https://claude.com/docs/claude-tag/users/use-cases/your-own-channel

Create a Slack channel for you and Claude Tag alone and run your work from it. See scratch questions, digests of channels you don't follow, a weekly status digest, follow-ups chased until they close, and a handoff that covers your time away.

A channel with just you and Claude in it works the same way any other channel does. This page is for anyone who wants a place for work that doesn't belong in any specific team's channel, like half-formed questions, personal digests, and the things you said you'd do.

## Your own channel versus a DM

A one-to-one DM is the other place to work alone with Claude, and the two surfaces run on different accounts. A DM session runs with your own claude.ai connectors, the work is attributed to you (pull requests excepted; the Claude GitHub App authors those), and usage bills to your seat. What Claude does there sits outside channel and workspace memory.

Your own channel runs with the connections an admin set for it, usage bills to the organization, and what Claude learns there accumulates as [channel memory](/docs/claude-tag/users/memory) that later threads build on. [Routines](/docs/claude-tag/users/proactivity) can post there on a schedule. When scratch work turns into a team task, the thread is ready to [hand to a teammate](#hand-a-thread-to-a-teammate).

Pick a DM for personal tasks on your own connections, or for data that shouldn't run through a shared channel connection. Pick your own channel for standing work, and for anything you might later hand off or show someone. [Pick the right surface](/docs/claude-tag/users/good-habits#pick-the-right-surface) compares both against a team channel.

## Set up the channel

1. Create a Slack channel and add Claude with `/invite @Claude`. Make the channel public unless the work needs to be private, so teammates can find and join the work. Either way, the channel keeps its own [memory](/docs/claude-tag/users/memory).
2. Ask `@Claude what can you access from this channel?`. None of the prompts below require a connection, and an admin can [add a connection](/docs/claude-tag/admins/add-connections) your work needs, like the issue tracker or GitHub.
3. Tell Claude how the channel should behave and ask it to remember, as in `@Claude remember for this channel: keep replies short, and format digests as tables`. Later sessions in the channel start from what you saved.

## Prompts to paste

Each prompt below is a Slack message. You paste it in your channel, Claude works with the channel's history and connections, and the result lands in that thread.

### Ask scratch questions

A question is half-formed, or the answer only matters to you. Ask it here instead of in a team channel.

```text wrap theme={null}
@Claude summarize the last week of #product-feedback and pull out anything about the export flow.
```

Naming a public channel works from here, since Claude's Slack search covers public channels in this workspace. For a channel's full history rather than what search finds, Claude needs to be a member of that channel too. The answers stay in your channel, where later sessions read them.

### Get a digest of channels you don't follow

Some channels matter to your work a few times a month, not daily. Have Claude watch them and post here when something is relevant.

```text wrap theme={null}
@Claude watch #product-announce, #eng-announce, and #design-announce. Once a day, post here anything relevant to the billing migration. Skip days with nothing.
```

Naming both the channels and the topic keeps the watch useful, and skipping empty days keeps this channel readable. Instead of skimming three announcement channels yourself, you read at most one post a day here.

### Track your week

Open threads pile up here the way they do in any project channel. A scheduled digest posts a weekly summary of where they all stand.

```text wrap theme={null}
@Claude every Friday at 3pm Pacific, post a digest of this channel: what closed this week, what's still open, and what hasn't moved in five days. Skip anything with a ✅ reaction.
```

Give the digest a concrete threshold, like five days without movement, and stalled work shows up without you asking for it. React ✅ to anything you consider done, and the digest drops it. Include the timezone in the message, since schedules run in UTC. To list, edit, or cancel scheduled work later, see [Manage standing work](/docs/claude-tag/users/proactivity#manage-standing-work).

### Hand a thread to a teammate

Scratch work sometimes turns into a team task. Suppose a thread in this channel started as a half-formed question about the export flow, grew into a reproducible bug, and the fix now belongs to your teammate Marta. That thread is ready to share as it stands, because anyone in the channel can steer a session by replying in it. Invite Marta to the channel (for a public channel, sharing the thread link works too) and ask for a handoff summary in the thread.

```text wrap theme={null}
@Claude summarize this thread for Marta: what's been tried, what's decided, and what's still open.
```

The summary gives Marta the state of the work in one message, with the full history above it. From there the thread is hers to continue, without re-mentioning @Claude or starting over.

If the work belongs in a team channel rather than yours, fork the thread there instead of inviting Marta in. Claude starts a new thread in the channel you name with your thread as background, and leaves a link in your channel so you can follow along.

```text wrap theme={null}
@Claude !fork #export-team summarize the export-flow bug for the team: what's been tried, what's decided, and what's still open.
```

The target must be a public channel that both you and Claude are in, and your own channel must be public for the fork to run. See [Fork a thread](/docs/claude-tag/users/commands#fork-a-thread).

### Chase your open follow-ups

Claude can track the work you've committed to but might have forgotten about. When you agree to do something in another channel, forward that message to this channel, or post a short note here describing the commitment. When the work is somewhere Claude can check through this channel's connections, like a pull request review you owe, include the link.

Then schedule a weekly sweep.

```text wrap theme={null}
@Claude every Monday at 9am Pacific, read this channel and post one line per thing I said I'd do that isn't done yet, with how long it's been open. Check anything linked before calling it done. Keep listing each item until I mark it with a ✅.
```

Monday's post lists each commitment in this channel that isn't done yet. React ✅ when you finish one and it drops off the list, and everything else comes back the next Monday.

## Cover your time away

Your channel can cover for you while you're out. Before you leave, post one handoff message here and pin it. Say who's covering, where each piece of work stands, what to point people at, and what holds until you're back. Then tell Claude to answer from it and to pause the channel's standing work.

```text wrap theme={null}
@Claude I'm out next week and Marta is covering. Where things stand: the billing migration is waiting on legal, the dashboard rebuild is paused until the design review closes, and the onboarding runbook is pinned in this channel. Leave the pricing config alone until I'm back. While I'm out, when anyone asks here, answer from this message and the channel's history. Pause this channel's scheduled posts until I say I'm back.
```

While you're out, a teammate who needs to know where a piece of work stands, or who owns it, tags `@Claude` in your channel and gets the answer from the pinned handoff message, the channel's history, and [channel memory](/docs/claude-tag/users/memory). If you set a Slack status or an out-of-office reply, point people to this channel in it.

The pause covers this channel's own routines, like the Friday digest and the Monday sweep this page sets up, so scheduled posts stop piling up unread. Anyone in the channel can [list, edit, or disable its standing work](/docs/claude-tag/users/proactivity#manage-standing-work), so a teammate can turn a routine back on early if the coverage needs it.

On your first morning back, ask Claude to catch you up.

```text wrap theme={null}
@Claude I'm back. Turn this channel's scheduled posts back on, and post one list of what needs me first, in priority order, built from what happened here while I was away.
```

The reply is one list of everything that happened here while you were away, ordered by what needs your attention first.

## Related resources

> [card] [Set up routines](/docs/claude-tag/users/proactivity)
>
> List, edit, or disable the standing work this page sets up

> [card] [Good habits](/docs/claude-tag/users/good-habits)
>
> Pick the right surface and write tasks that close